AI Fluency
Learn what AI is good at, where it breaks down, and how to work with it effectively.
Start here
AI Fluency: Framework and foundations
Learn to collaborate with AI effectively, efficiently, ethically, and safely using the 4D framework: Delegation, Description, Discernment, and Diligence.
AI capabilities and limitations
Build an accurate mental model of what large language models can and cannot do: next-token prediction, knowledge, working memory, steerability, and context limits.
Building effective human-agent teams (beta)
Explore the benefits of moving from single-player to multiplayer AI and learn how to prepare your team for the shift.
Understand how AI behaves
The 4 Ds of AI Fluency — Behavioral Indicators
This tutorial offers a full list of the AI fluency behaviors cited in the Anthropic Education Report. It's a quick reference to help you understand what each behavior looks like alongside specific tactics you can try in your day-to-day work.
What happens when you talk to AI?
When you send a message to an AI, there's a moment where it appears to be “thinking.” But what's actually happening? This video walks you through what's going on under the hood.
Can you trust what AI tells you?
Ask an AI a question and the answer comes back confident, well-organized, maybe even cited. Can you trust it?
What does AI know about me?
People sometimes ask AI things they wouldn't broadcast, like medical questions, money worries, and emails they're nervous to send. So when you give it details, what does it actually know?
Why do AI models hallucinate?
Learn what AI researchers mean when they talk about hallucination in AI models, why it may occur, and tactics you can use to spot this in your conversations.
What is sycophancy in AI models?
Learn what AI researchers mean when they talk about sycophancy, when it's more likely to show up in conversations, and tactics you can use to steer AI towards truth.
Why does bias exist in AI models?
Learn what bias is, why it may occur, and tactics you can use to spot bias in your AI conversations.
Writing an AI diligence statement
Create transparent, specific disclosures of AI use in your work
Tokens: why some inputs cost more than others
Claude usage is measured in tokens. Whether you're monitoring a usage bill or wondering when a rate limit will kick in, tokens are the unit of measurement. Learn what a token is, predict how many a piece of text will use, and see how tokens encode meaning.
How context affects Claude's performance and cost
Everything Claude knows about the world was either baked into the model during training, or is part of the current context. Learn where Claude's answers come from, where you might be using more tokens than expected, and how to be intentional about the tradeoff between cost and quality.
Anthropic Education Report: How people check Claude's work
We asked 129 Claude Academy participants what discernment looks like when they work with Claude. Checking Claude's work usually means verifying it against something external, lack of domain expertise is the biggest barrier, and errors caught too late spur new discernment habits.
Choose your edition
Teach and facilitate
- Teaching AI FluencyCourse7 lessons · 1 quizCourse7 lessons · 1 quiz
- AI Fluency for pK-12 Train the TrainerCourse4 lessonsCourse4 lessons
- Getting good at Claude: A research-backed curriculumTutorial6 minTutorial6 min
- Anthropic Education Report: The AI Fluency IndexTutorial10 minTutorial10 min
- A discussion guide for the AI Fluency IndexTutorial10 minTutorial10 min