Claude Code, the Claude API, and agents
What Claude Code is, how it works, and the core workflows for real work.
Run long, hands-off sessions you can trust.
Write skills that Claude Code follows when a task calls for them.
Split a big task across subagents that work in parallel.
Start from your first API call, even if you’ve only used Claude in chat.
Connect Claude to outside services with your own MCP server.
Test your prompts and choose a model with a small eval on your own data.