Claude for personal use
Make Claude part of how you think, learn, and get things done, starting from your very first conversation.
Start here
Claude 101
Collaborate with Claude on work you care about, from your first message to a result you're ready to share.
Getting started with Claude
What Claude can do, how to write your first prompt, and how to set up a task with your own files and tools.
Explore what Claude can do for you
New to Claude? Start here. Tell Claude your role and get a personalized guide to the capabilities that will matter for your work.
Build your AI fluency
AI Fluency: Framework and foundations
Learn to collaborate with AI effectively, efficiently, ethically, and safely using the 4D framework: Delegation, Description, Discernment, and Diligence.
AI capabilities and limitations
Build an accurate mental model of what large language models can and cannot do: next-token prediction, knowledge, working memory, steerability, and context limits.