Collaborating with AI
Learn the AI Fluency framework for collaborating with AI safely and effectively.
Start here
AI Fluency: Framework and foundations
Learn to collaborate with AI effectively, efficiently, ethically, and safely using the 4D framework: Delegation, Description, Discernment, and Diligence.
The 4 Ds of AI Fluency — Behavioral Indicators
This tutorial offers a full list of the AI fluency behaviors cited in the Anthropic Education Report. It's a quick reference to help you understand what each behavior looks like alongside specific tactics you can try in your day-to-day work.
Writing an AI diligence statement
Create transparent, specific disclosures of AI use in your work
Choose your edition
Anthropic Education Reports
Anthropic Education Report: The AI Fluency Index
Anthropic's AI Fluency Index measures 11 observable behaviors across thousands of Claude.ai conversations to understand how people develop AI collaboration skills.
Anthropic Education Report: How people check Claude's work
We asked 129 Claude Academy participants what discernment looks like when they work with Claude. Checking Claude's work usually means verifying it against something external, lack of domain expertise is the biggest barrier, and errors caught too late spur new discernment habits.
Anthropic Education Report: How university students use Claude
How university students bring Claude into their academic work, drawn from real conversations rather than surveys.
Anthropic Education Report: How educators use Claude
Research on 74,000 educator conversations shows how faculty use Claude for teaching, research, and building learning tools.