Claude for higher education
Build AI fluency across your campus. Courses, guides, and workflows for faculty, students, researchers, and the teams bringing Claude to their institution.
Start here
AI Fluency for educators
Helps faculty, instructional designers, and education leaders apply the 4D AI Fluency framework to course design, learning materials, and teaching practice.
Course4 lessons · 1 quiz1.5 hr
AI Fluency for students
Helps students build AI fluency skills for learning, career planning, and academic success through responsible AI collaboration. Applies the 4D framework (delegation, description, discernment, diligence) to student life.
Course5 lessons · 1 quiz3 hr
Claude 101
Learn to use Claude for everyday work, from your first conversation and effective prompting to projects, artifacts, skills, and connected tools.
Course13 lessons · 1 quiz2.5 hr