Building effective human-agent teams
Learn how people and AI agents work together as one team, hear from companies already doing it, and get started with Claude Tag or build your own agent.
How human-agent teams work
Building effective human-agent teams (beta)
Explore the benefits of moving from single-player to multiplayer AI and learn how to prepare your team for the shift.
Building AI-fluent organizations
Three levers drive organizational transformation with AI: the mindsets people hold, the AI-related skills they can use on complex tasks, and the access they have. For leaders building a culture of AI fluency, these levers work as one system.
Insights from companies building human-agent teams
Lessons from Anthropic on building effective human-agent teams
How work with AI is moving from single-player to multiplayer, with examples from Anthropic's own teams.
Turning conversation into knowledge: how Slack builds human-agent teams
A conversation with Jaime DeLanghe, Chief Product Officer at Slack.
Build a human-agent team with Claude Tag
Best practices for using Claude Tag
How to work with Claude Tag across your org: setting up where it has context, writing a task that goes well, and moving from one-off requests to work it runs on its own.
Tasks to try with Claude Tag in your workspace
A catalog of tasks to try handing to Claude Tag once it's in your workspace, each with the prompt that starts it and what comes back.
Hand Claude Tag your first task
Check that Claude Tag has been added to your Slack channel, then send it your first message.
Build your own multiplayer agent
What is Claude Managed Agents?
Claude Managed Agents is a suite of APIs for building production-ready agents. You define the tools, environments, and success criteria.
Get started with Claude Managed Agents
For developers: create your first autonomous agent with the Claude API.