Claude for K-12
Support the craft behind great teaching. Courses, guides, and classroom workflows for K-12 teachers, coaches, and district teams.
Start here
AI Fluency for pK–12 educators
Helps pK-12 educators build practical AI fluency through the 4D Framework, supporting student learning while staying true to their mission and values. Created in partnership with Teach For America.
Course10 lessons · 1 quiz3 hr
AI Fluency for pK-12 Train the Trainer
This course empowers pK–12 educators to lead AI fluency training for their colleagues — equipping them with a ready-to-run workshop kit grounded in the 4D Framework, while staying true to educators' mission and values.
Course4 lessons45 min
Claude for Teachers in action
See an elementary school teacher use Claude for Teachers to reflect on each day's lesson and plan tomorrow's, on a schedule she sets.
Tutorial