Claude for nonprofits
Make a small team go further. Courses, guides, and workflows for nonprofit staff and admins, from grant research and donor outreach to impact reports, volunteer programs, and setting up Claude for your organization.
Start here
Getting started with Claude for nonprofits
Learn how to access Claude's nonprofit pricing, connect to fundraising and donor management tools, and get your team started.
Claude for nonprofits partnership guide for all users
A self-paced guide to help nonprofit staff build confidence with Claude and discover practical applications for their role.
AI Fluency for nonprofits
Build practical AI collaboration skills for nonprofit work using the 4D Framework: Delegation, Description, Discernment, and Diligence. Covers research, writing, data analysis, and organization-wide AI adoption while staying true to your mission and values.
See Claude for Nonprofits in action
Teach Claude where your nonprofit keeps everything
Tell Claude where things live, once. An operations lead who is new to Claude asks it to learn where her organization keeps everything.
Find funders and report on grants with Claude for Nonprofits
Create a map of where your records are kept and a voice guide, then follow a nonprofit as it finds funders and drafts a grant report. In each step you ask Claude for research or a first draft based on your organization's documents, then review it before you use it.
Plan a year-end campaign with Claude
A year-end campaign on five hours a week. An operations lead at an organization with no marketing staff has a year-end campaign to plan.
Hire and onboard a new team member with Claude
From open role to first 90 days. An operations manager has an open seat for a development associate.
Check your AI use policy with Claude
“Can I put our donor list into Claude?” A development associate has thank-you letters to write and takes care with donor information, so she asks before connecting any tools or sharing the list.
Work smarter with Claude
Fundraising and development
Programs and volunteers
Measurement and evaluation
Finance, strategy, and governance
Communications and marketing
Connect your nonprofit tools
For admins: set up your organization
- Claude for Nonprofits: Data handling and your AI use policyTutorial25 minTutorial25 min
- Claude Enterprise Administrator GuideTutorial20 minTutorial20 min
- Generate an AI policyUse case15 minUse case15 min
- Claude Cowork Enterprise Admin GuideTutorial20 minTutorial20 min
- Scaling workflows with Claude at your organization Tutorial15 minTutorial15 min
Webinars
- Claude for nonprofits: an admin's guide to data handling and AI policy claude.com(opens in new tab)claude.com
- Claude for nonprofits: a staff guide to making Claude useful on day one claude.com(opens in new tab)claude.com
- Claude for nonprofits: moving your workflow beyond chat claude.com(opens in new tab)claude.com
- Claude IT setup for nonprofits claude.com(opens in new tab)claude.com