Claude for small business
Every day millions of small businesses use AI to manage finances, develop marketing materials, and ultimately provide the essential goods and services that their customers and communities depend on. These resources are designed to help you get the most out of AI for your business.
Start here
AI Fluency for small businesses
Helps small business owners and staff build practical AI collaboration skills using the 4D Framework: Delegation, Description, Discernment, and Diligence. Applies the framework to everyday business tasks like research, customer data, and operations while staying true to your mission and values.
How to install and use the Claude for Small Business plugin
Install the plugin, see what's in it, customize it for your business, and run your first task. By the end, you'll have the plugin tailored to your business and a first task already done.
Using Claude for your small business
Walk through three workflows from the Small Business plugin — plan payroll, close the month, get a Monday brief — and what Claude does at each step.
Build your AI foundations
Work smarter with Claude
- Getting started with ClaudeTutorial5 minTutorial5 min
- Get started in Claude Cowork in three stepsTutorial4 minTutorial4 min
- Choosing between Claude Cowork or ChatTutorial5 minTutorial5 min
- Choosing a Claude model for knowledge workersTutorial7 minTutorial7 min
- Getting started with connectorsTutorial4 minTutorial4 min
- Intro to ProjectsTutorial7 minTutorial7 min